# <img src=".github/logo.svg" alt="" width="32"> Anthropic SDK for Google Vertex

[![NPM version](https://img.shields.io/npm/v/@anthropic-ai/vertex-sdk.svg?color=blue)](https://npmjs.org/package/@anthropic-ai/vertex-sdk)

This library provides convenient access to the Claude API via Google Vertex AI. See the [documentation](https://platform.claude.com/docs/en/build-with-claude/claude-on-vertex-ai) for more details.

For the direct Claude API at api.anthropic.com, see [`@anthropic-ai/sdk`](https://github.com/anthropics/anthropic-sdk-typescript).

## Installation

```sh
npm install @anthropic-ai/vertex-sdk
```

## Usage

<!-- prettier-ignore -->
```js
import { AnthropicVertex } from '@anthropic-ai/vertex-sdk';

// Reads from the `CLOUD_ML_REGION` & `ANTHROPIC_VERTEX_PROJECT_ID` environment variables.
// Additionally goes through the standard `google-auth-library` flow.
const client = new AnthropicVertex();

async function main() {
  const result = await client.messages.create({
    messages: [
      {
        role: 'user',
        content: 'Hey Claude!',
      },
    ],
    model: 'claude-sonnet-5-6',
    max_tokens: 300,
  });
  console.log(JSON.stringify(result, null, 2));
}

main();
```

For more details on how to use the SDK, see the [README.md for the main Anthropic SDK](https://github.com/anthropics/anthropic-sdk-typescript/tree/main#readme) which this library extends.

## Authentication

This library supports multiple authentication methods:

### Default authentication

The client automatically uses the default [Google Cloud authentication flow](https://cloud.google.com/docs/authentication):

```js
import { AnthropicVertex } from '@anthropic-ai/vertex-sdk';

// Uses default authentication and environment variables
const client = new AnthropicVertex({
  region: 'global',
  projectId: 'my-project-id',
});
```

### Custom GoogleAuth configuration

You can customize the authentication using the `googleAuth` option:

```js
import { AnthropicVertex } from '@anthropic-ai/vertex-sdk';
import { GoogleAuth } from 'google-auth-library';

const client = new AnthropicVertex({
  googleAuth: new GoogleAuth({
    scopes: 'https://www.googleapis.com/auth/cloud-platform',
    keyFile: '/path/to/service-account.json',
  }),
  region: 'global',
  projectId: 'my-project-id',
});
```

### Pre-configured AuthClient

For advanced use cases [like impersonation](https://cloud.google.com/docs/authentication/use-service-account-impersonation), you can provide a pre-configured `AuthClient`:

```js
import { AnthropicVertex } from '@anthropic-ai/vertex-sdk';
import { GoogleAuth, Impersonated } from 'google-auth-library';

// Create an impersonated credential
const authClient = new Impersonated({
  sourceClient: await new GoogleAuth().getClient(),
  targetPrincipal: 'impersonated-account@projectID.iam.gserviceaccount.com',
  lifetime: 30,
  delegates: [],
  targetScopes: ['https://www.googleapis.com/auth/cloud-platform'],
});

const client = new AnthropicVertex({
  authClient,
  region: 'global',
  projectId: 'my-project-id',
});
```

## Requirements

TypeScript >= 4.5 is supported.

The following runtimes are supported:

- Node.js 18 LTS or later ([non-EOL](https://endoflife.date/nodejs)) versions.
- Deno v1.28.0 or higher, using `import { AnthropicVertex } from "npm:@anthropic-ai/vertex-sdk"`.
- Bun 1.0 or later.
- Cloudflare Workers.
- Vercel Edge Runtime.
- Jest 28 or greater with the `"node"` environment (`"jsdom"` is not supported at this time).
- Nitro v2.6 or greater.

Note that React Native is not supported at this time.

If you are interested in other runtime environments, please open or upvote an issue on GitHub.
